# Claude Agent SDK Demos

> ⚠️ **IMPORTANT**: These are demo applications by Anthropic. They are intended for local development only and should NOT be deployed to production or used at scale.

This repository contains multiple demonstrations of the [Claude Agent SDK](https://platform.claude.com/docs/en/agent-sdk/overview), showcasing different ways to build AI-powered applications with Claude.

## Available Demos

### 📧 [Email Agent](./email-agent)
An in-development IMAP email assistant that can:
- Display your inbox
- Perform agentic search to find emails
- Provide AI-powered email assistance

### 📊 [Excel Demo](./excel-demo)
Demonstrations of working with spreadsheets and Excel files using Claude.

### 👋 [Hello World](./hello-world)
A simple getting-started example to help you understand the basics of the Claude Agent SDK.

### 🔄 [Hello World V2](./hello-world-v2)
Examples for the V2 Session API (`unstable_v2_*`): separate `send()`/`stream()` instead of a single `query()` generator, with multi-turn conversation and session persistence patterns.

### 🔬 [Research Agent](./research-agent)
A multi-agent research system that coordinates specialized subagents to research topics and generate comprehensive reports:
- Breaks research requests into subtopics
- Spawns parallel researcher agents to search the web
- Synthesizes findings into detailed reports
- Demonstrates detailed subagent activity tracking

### 🎨 [AskUserQuestion Previews](./ask-user-question-previews)
A branding assistant that renders AskUserQuestion options as visual HTML preview cards instead of plain text labels:
- Opts in to `previewFormat: "html"` so each option includes a styled HTML mockup
- Round-trips questions from the SDK's `canUseTool` callback to a browser over WebSocket
- Demonstrates plan mode steering Claude toward clarifying questions before acting

### 💬 [Simple Chat App](./simple-chatapp)
A React + Express chat UI backed by the SDK, showing a full conversation loop over WebSocket with streaming responses.

### 📄 [Resume Generator](./resume-generator)
Generates a one-page `.docx` resume by web-searching a person's name (LinkedIn, GitHub, news) and assembling the findings.

## Quick Start

Each demo has its own directory with dedicated setup instructions. Navigate to the specific demo folder and follow its README for setup and usage details.


## Prerequisites

- [Bun](https://bun.sh) runtime (or Node.js 18+)
- An Anthropic API key ([get one here](https://console.anthropic.com))

## Getting Started

1. **Clone the repository**
```bash
git clone https://github.com/anthropics/claude-agent-sdk-demos.git
cd claude-agent-sdk-demos
```

2. **Choose a demo and navigate to its directory**
```bash
cd email-agent  # or excel-demo, or hello-world
```

3. **Follow the demo-specific README** for setup and usage instructions

## Resources

- [Claude Agent SDK Documentation](https://platform.claude.com/docs/en/agent-sdk)
- [API Reference](https://platform.claude.com/docs/en/agent-sdk/api-reference)
- [GitHub Issues](https://github.com/anthropics/claude-agent-sdk-demos/issues)

## Support

These are demo applications provided as-is. For issues related to:
- **Claude Agent SDK**: [SDK Documentation](https://platform.claude.com/docs/en/agent-sdk)
- **Demo Issues**: [GitHub Issues](https://github.com/anthropics/sdk-demos/issues)
- **API Questions**: [Anthropic Support](https://support.anthropic.com)

## License

MIT - This is sample code for demonstration purposes.
